# GitHub integration
Source: https://claude.com/docs/connectors/github/index

Add a GitHub repository to a conversation, or files and folders from a repository to a project, so Claude can read your code

The GitHub integration lets you add a GitHub repository to a conversation, or files and folders from a repository to a project, so Claude can read your code and answer development questions with that context. It's available on every plan, including Free, and works with public repositories and with private repositories you grant access to.

By the end of this page you have added repository content to a chat or a project and asked Claude about it. Claude reads file names and contents only: it doesn't see commit history, pull requests, or issues.

> [!NOTE]
>
> If you want Claude to edit code, run commands, and open pull requests in your repository, see [Claude Code](https://code.claude.com/docs).

## Add repository content

You can add repository content to a single conversation, or to a [project](https://support.claude.com/en/articles/9517075-what-are-projects), a workspace in Claude where a set of chats share the same background documents. Choose the tab below for where you want the content available.

> [tab] In a chat
>
> In a chat, the **Add from GitHub** option appears only after your GitHub account is connected to Claude. To connect your GitHub account, follow these steps:
>
> 1. Go to the [GitHub integration's page](https://claude.ai/customize/connectors/integration-github) in Claude.
> 2. Select **Connect** or **Add**, whichever the page shows for GitHub.
>
> After your GitHub account is connected, add a repository to a chat:
>
> **1. Open the add menu**
>
> In the conversation, select **+** at the lower left of the message box.
>
> **2. Choose GitHub**
>
> Select **Add from GitHub**.
>
> **3. Pick a repository**
>
> Search the repositories you have access to, or paste a repository URL.
>
> **4. Add the repository**
>
> Select **Add repository**. Claude adds the repository's URL to your message.
>
> **5. Send your message**
>
> Send your question.

> [tab] In a project
>
> You can add repository content only to a private project, one you haven't shared with other people. In a shared project, the **GitHub** option is dimmed and shows **Only accessible from private projects**.
>
> If your GitHub account isn't connected to Claude yet, selecting **GitHub** sends you to GitHub to sign in before you continue.
>
> **1. Open project knowledge**
>
> Open the project and, in its project knowledge section, select **+**.
>
> **2. Choose GitHub**
>
> Select **GitHub**.
>
> **3. Pick a repository**
>
> Search the repositories you have access to, or paste a repository URL.
>
> **4. Select files and folders**
>
> Use the file browser to select the files and folders you want Claude to read.
>
> **5. Add the files**
>
> Select **Add files**.
>
> The selected content is added to the project's knowledge.

## Grant Claude access to a private repository

When you pick a private repository that Claude doesn't have access to yet, or paste its URL, the **Add content from GitHub** dialog shows **Claude cannot access that resource. If you know that it exists, you may first need to grant or request access here.** The **here** link in that message opens the Claude GitHub App installation page on GitHub, where you have two options:

* **Grant access yourself**: allow Claude access to all of your repositories or only to specific ones
* **Request access**: for a repository owned by a GitHub organization you don't administer, ask for access. The organization's administrators receive an email notification from GitHub.

After access is granted, pick the repository again.

## Try the connector

After you add repository content, ask Claude something that depends on the code you added. For example, ask Claude:

* Explain how request authentication works in this repository
* Where is the retry logic, and what happens when it gives up?

Claude doesn't see commit history, pull requests, issues, or repository metadata. [Review what Claude retrieves from GitHub](#review-what-claude-retrieves-from-github) has the full list.

## Keep repository content current

After you add a repository to a project, use these controls in your project knowledge to keep its content current:

* **Sync**: select **Sync now** on the repository in your project knowledge to fetch the latest changes, especially before a new analysis or after major changes to the repository
* **Multiple repositories**: you can add several repositories for broader context, as long as the selected content fits within Claude's context window
* **Lost access**: if you lose access to a repository, you can no longer view its contents in projects where it was added. The repository preview is removed, but your conversation history remains

### Change which files Claude reads in a project

You can change which files and folders Claude reads from a repository you already added to a project.

1. Open the project.
2. In your project knowledge, select the repository.
3. Select the files and folders you want Claude to read.
4. Select **Update**.

## Review what Claude retrieves from GitHub

The table lists what the integration reads from a repository and what it leaves out.

| Retrieved | Not retrieved |
| - | - |
| File names | Commit history |
| File contents | Pull requests |
| Branch content | Issues |
| | Repository metadata |

## Best practices

These habits help when you add repository content to a project:

* **Start small**: begin with a small subset of the codebase to see how Claude interprets your code
* **Select files thoughtfully**: include the files central to your task while staying within token limits
* **Iterate and refine**: ask follow-up questions when an initial response needs clarification
* **Combine with human expertise**: treat Claude's analysis as a starting point for team discussion
* **Sync regularly**: refresh the GitHub sync periodically, especially before a new analysis or after major repository changes

## Troubleshooting

The GitHub integration is built into Claude and managed from [its own page](https://claude.ai/customize/connectors/integration-github), whether or not you've connected it.

### Add from GitHub doesn't appear in a chat

The **+** menu in a chat shows **Add from GitHub** only after your GitHub account is connected to Claude. Go to the [GitHub integration's page](https://claude.ai/customize/connectors/integration-github) in Claude and select **Connect** or **Add**, whichever the page shows for GitHub. Then open the **+** menu in the chat again.

On Team and Enterprise plans, you can connect your GitHub account only while GitHub is turned on for your organization. If the GitHub integration's page doesn't open, or doesn't let you connect, ask someone who manages your organization's settings to turn it on in [**Organization settings > Connectors**](https://claude.ai/admin-settings/connectors).

### Claude cannot access that resource

Claude couldn't reach the repository you picked or pasted. If the repository exists, it's most likely private and Claude doesn't have access to it yet. Follow [Grant Claude access to a private repository](#grant-claude-access-to-a-private-repository), then pick the repository again.

## Next steps

* [Add a connector from the directory](/docs/connectors/getting-started#add-a-connector-from-the-directory): find a connector for another service in the directory and connect it
* [Connectors directory](/docs/connectors/directory): browse verified and community integrations